# Claude for Office — Direct Cloud Setup

Admin tooling for configuring the Claude Office add-in to call your own cloud
(Vertex AI, Bedrock, or an LLM gateway) instead of Anthropic's API.

## Install

```bash
claude plugin marketplace add anthropics/financial-services
claude plugin install claude-for-msft-365-install@claude-for-financial-services
```

Then inside the session: `/claude-for-msft-365-install:setup`

## Update

Pull the latest version of the plugin:

```bash
claude plugin update claude-for-msft-365-install@claude-for-financial-services
```

Restart the session to apply. Re-run `/claude-for-msft-365-install:setup` only
if you need to regenerate the manifest with new options.

## Bootstrap

For per-user MCP servers, skills, or dynamic config, host a bootstrap endpoint
and point the add-in at it:

```bash
claude plugin marketplace add anthropics/financial-services   # if not already added
claude plugin install claude-for-msft-365-install@claude-for-financial-services
```

Then inside the session: `/claude-for-msft-365-install:bootstrap`

## Commands

| Command | What it does |
|---|---|
| `/claude-for-msft-365-install:setup` | Interactive wizard — provisions cloud resources, admin consent, writes manifest |
| `/claude-for-msft-365-install:manifest` | Generate the customized add-in manifest XML |
| `/claude-for-msft-365-install:consent` | Azure admin consent URL for the add-in's app registration |
| `/claude-for-msft-365-install:update-user-attrs` | Write per-user config via Microsoft Graph extension attributes |
| `/claude-for-msft-365-install:bootstrap` | Build the bootstrap endpoint — per-user MCP servers, skills, dynamic config |
| `/claude-for-msft-365-install:debug` | Diagnose deployment issues — stale config, connect failures, missing add-in |
| `/claude-for-msft-365-install:export-data` | Export a copy of a user's chat history, skills, and MCP registrations |

## Exporting user data

Chat history, uploaded skills, MCP registrations, memory, and settings live in browser
storage on the user's own machine. Anthropic does not back up this data and
cannot restore it into the add-in.

The export scripts are **read only**: they read Office's storage and write
only to the folder you name. They never modify, move, or delete anything in
Office. With no arguments they just print what they found. The export contains
sign-in credentials and connector tokens as well as conversation text, so treat
the output folder as a secret.

```bash
./scripts/export-addin-data.sh                       # macOS: list
(umask 077; ./scripts/export-addin-data.sh --out ~/claude-export)
```
```powershell
.\scripts\export-addin-data.ps1                      # Windows: list
.\scripts\export-addin-data.ps1 -Out "$env:USERPROFILE\claude-export"
```

**Changing the add-in does not move or delete the data.** Storage is keyed by
the origin the add-in is served from, not by add-in ID, so replacing the
manifest, reinstalling, or moving between a sideloaded manifest and the store
listing all leave it in place. Export before a machine is rebuilt, or — on
Windows especially — before anyone clears the Office add-in cache, since
`Wef` holds the add-in's storage as well as the manifest cache.

See `/claude-for-msft-365-install:export-data` for the exact on-disk paths and
what to check when history looks missing.
